# Enterprise Search

An enterprise search plugin primarily designed for [Cowork](https://claude.com/product/cowork), Anthropic's agentic desktop application — though it also works in Claude Code. Search across all your company's tools in one place — email, chat, documents, and wikis — without switching between apps.

---

## How It Works

One query searches all your connected tools simultaneously. Claude decomposes your question, runs targeted searches across every source, and synthesizes the results into a single coherent answer with source attribution.

```
You: "What did we decide about the API redesign?"
              ↓ Claude searches
~~chat: #engineering thread from Tuesday with the decision
~~email: Follow-up email from Sarah with the spec
~~cloud storage: Updated API design doc (modified yesterday)
              ↓ Claude synthesizes
"The team decided on Tuesday to go with REST over GraphQL.
 Sarah sent the updated spec Thursday. The design doc
 reflects the final approach."
```

No tab switching. No remembering which tool has what. Ask the question, get the answer.

---

## What It Searches

> If you see unfamiliar placeholders or need to check which tools are connected, see [CONNECTORS.md](CONNECTORS.md).

Connect any combination of sources. The more you connect, the more complete your answers.

| Source | What it finds |
|--------|---------------|
| **~~chat** | Messages, threads, channels, DMs |
| **~~email** | Emails, attachments, conversations |
| **~~cloud storage** | Docs, sheets, slides, PDFs |
| **Wiki / Knowledge Base** | Internal documentation, runbooks |
| **Project Management** | Tasks, issues, epics, milestones |
| **CRM** | Accounts, contacts, opportunities |
| **Ticketing** | Support tickets, customer issues |

Each source is an MCP connection. Add more sources in your MCP settings to expand what Claude can search.

---

## Commands

| Command | What it does |
|---------|--------------|
| `/search` | Search across all connected sources in one query |
| `/digest` | Generate a daily or weekly digest of activity across all sources |

### Search

```
/enterprise-search:search what's the status of Project Aurora?
/enterprise-search:search from:sarah about:budget after:2025-01-01
/enterprise-search:search decisions made in #product this week
```

Supports filters: `from:`, `in:`, `after:`, `before:`, `type:` — applied intelligently across each source's native query syntax.

### Digest

```
/enterprise-search:digest --daily      # What happened today across all sources
/enterprise-search:digest --weekly     # Weekly rollup grouped by project/topic
```

Highlights action items, decisions, and mentions of you. Groups activity by topic so you can skim what matters.

---

## Skills

Three skills power the search experience:

**Search Strategy** — Query decomposition and source-specific translation. Breaks your natural language question into targeted searches per source, handles ambiguity, and falls back gracefully when sources are unavailable.

**Source Management** — Knows which MCP sources are available, guides you to connect new ones, manages source priority, and handles rate limits.

**Knowledge Synthesis** — Combines results from multiple sources into coherent answers. Deduplicates cross-source information, attributes sources, scores confidence based on freshness and authority, and summarizes large result sets.

---

## Example Workflows

### Finding a decision

```
You: /enterprise-search:search when did we decide to switch to Postgres?

Claude searches:
  ~~chat → #engineering, #infrastructure for "postgres" "switch" "decision"
  ~~email → threads with "postgres" in subject
  ~~cloud storage → docs mentioning database migration

Result: "The decision was made March 3 in #infrastructure (link).
         Sarah's email on March 4 confirmed the timeline.
         The migration plan doc was updated March 5."
```

### Catching up after time off

```
You: /enterprise-search:digest --weekly

Claude scans:
  ~~chat → channels you're in, DMs, mentions
  ~~email → inbox activity
  ~~cloud storage → docs shared with you or modified

Result: Grouped summary by project with action items
        flagged and decisions highlighted.
```

### Finding an expert

```
You: /enterprise-search:search who knows about our Kubernetes setup?

Claude searches:
  ~~chat → messages about Kubernetes, k8s, clusters
  ~~cloud storage → docs authored about infrastructure
  Wiki → runbooks and architecture docs

Result: "Based on message history and doc authorship,
         Alex and Priya are your go-to people for k8s.
         Here's the main runbook (link)."
```

---

## Getting Started

```bash
# 1. Install
claude plugin marketplace add anthropics/knowledge-work-plugins
claude plugin install enterprise-search@knowledge-work-plugins

# 2. Search across everything
/enterprise-search:search [your question here]

# 3. Get a digest
/enterprise-search:digest --daily
```

The more sources you connect via MCP, the more complete your search results. Start with ~~chat, ~~email, and ~~cloud storage, then add your wiki, project management tool, and CRM as needed.

---

## Philosophy

Knowledge workers spend hours every week hunting for information scattered across tools. The answer exists somewhere — in a Slack thread, an email chain, a doc, a wiki page — but finding it means searching each tool individually, cross-referencing results, and hoping you checked the right place.

Enterprise Search treats all your tools as one searchable knowledge base. One query, all sources, synthesized results. Your company's knowledge shouldn't be locked in silos. Search everything at once.
